# Cancellation
Source: https://modelcontextprotocol.io/specification/2026-07-28/basic/patterns/cancellation

The Model Context Protocol (MCP) supports optional cancellation of in-progress requests
through notification messages. A client **SHOULD** send a cancellation notification
to indicate that a request it previously issued should be terminated.

A server **MUST** send `notifications/cancelled`
referencing a `subscriptions/listen` request ID when it tears down that subscription
stream (see [Subscriptions][subscriptions]). Servers **MUST NOT** send
`notifications/cancelled` for any other purpose.

## Cancellation Flow

When a client wants to cancel an in-progress request, it sends a `notifications/cancelled`
notification containing:

* The ID of the request to cancel
* An optional reason string that can be logged or displayed

```json theme={null}
{
  "jsonrpc": "2.0",
  "method": "notifications/cancelled",
  "params": {
    "requestId": "123",
    "reason": "User requested cancellation"
  }
}
```

## Transport-Specific Cancellation

How a client signals cancellation depends on the transport:

* **Streamable HTTP**: Closing the SSE response stream is the cancellation signal.
  The server **MUST** treat a client disconnect as cancellation of that request. No
  `notifications/cancelled` message is required or expected.
* **stdio**: There is no per-request stream to close. The client **MUST** send a
  `notifications/cancelled` notification referencing the request ID.

## Timeouts

Implementations **SHOULD** establish timeouts for all sent requests, to prevent hung
connections and resource exhaustion. When the request has not received a success or error
response within the timeout period, the sender **SHOULD** cancel the request and stop
waiting for a response. As described in
[Transport-Specific Cancellation](#transport-specific-cancellation), this means:

* **Streamable HTTP**: closing the response stream for the request, which constitutes
  cancellation.
* **stdio**: sending a `notifications/cancelled` notification referencing the request ID.

SDKs and other middleware **SHOULD** allow these timeouts to be configured on a
per-request basis.

Implementations **MAY** choose to reset the timeout clock when receiving a
[progress notification](/specification/2026-07-28/basic/patterns/progress) corresponding to
the request, as this implies that work is actually happening. However, implementations
**SHOULD** always enforce a maximum timeout, regardless of progress notifications, to
limit the impact of a misbehaving client or server.

## Behavior Requirements

1. Cancellation notifications **MUST** only reference requests that:
   * Were previously issued by the client
   * Are believed to still be in-progress
2. Server-sent cancellation notifications **MUST** reference a
   `subscriptions/listen` request, to terminate that subscription stream
3. Servers receiving cancellation notifications **SHOULD**:
   * Stop processing the cancelled request
   * Free associated resources
   * Not send a response for the cancelled request
4. Servers **MAY** ignore cancellation notifications if:
   * The referenced request is unknown
   * Processing has already completed
   * The request cannot be cancelled
5. The client **SHOULD** ignore any response to the cancelled request that arrives
   afterward

## Timing Considerations

Due to network latency, cancellation notifications may arrive after request processing
has completed, and potentially after a response has already been sent.

Both parties **MUST** handle these race conditions gracefully:

```mermaid theme={null}
sequenceDiagram
   participant Client
   participant Server

   Client->>Server: Request (ID: 123)
   Note over Server: Processing starts
   Client--)Server: notifications/cancelled (ID: 123)
   alt
      Note over Server: Processing may have<br/>completed before<br/>cancellation arrives
   else If not completed
      Note over Server: Stop processing
   end
```

## Implementation Notes

* Both parties **SHOULD** log cancellation reasons for debugging
* Application UIs **SHOULD** indicate when cancellation is requested

## Error Handling

Invalid cancellation notifications **SHOULD** be ignored:

* Unknown request IDs
* Already completed requests
* Malformed notifications

This maintains the "fire and forget" nature of notifications while allowing for race
conditions in asynchronous communication.

[subscriptions]: /specification/2026-07-28/basic/patterns/subscriptions