# Overview
Source: https://modelcontextprotocol.io/specification/2026-07-28/basic/patterns/index

This page defines the message patterns of the core protocol: the ways a
client and server compose JSON-RPC
[requests, responses, and notifications](/specification/2026-07-28/basic/index#messages)
into interactions. Every
[transport](/specification/2026-07-28/basic/transports) carries all of these
patterns; transports differ only in how messages are framed and delivered.

Every interaction begins with the client:

* The **client** sends JSON-RPC *requests* and *notifications*.
* The **server** answers each request with a JSON-RPC *response* (a result
  or error), optionally preceded by *notifications* scoped to that request.

Servers **MUST NOT** initiate JSON-RPC requests, and clients do not send
JSON-RPC responses.

## Request and Response

The client sends a request; the server answers it with a result or an error.
While the request is in flight, the server **MAY** send notifications scoped
to it, such as
[`notifications/progress`](/specification/2026-07-28/basic/patterns/progress)
and [`notifications/message`](/specification/2026-07-28/server/utilities/logging).

```mermaid theme={null}
sequenceDiagram
    participant Client
    participant Server

    Client->>Server: request
    Server-->>Client: notifications/progress (optional)
    Server-->>Client: response
```

## Multi Round-Trip Requests

When a server needs client input (sampling, elicitation, or roots) to
complete a request, it answers with an
[`InputRequiredResult`](/specification/2026-07-28/basic/patterns/mrtr#inputrequiredresult)
and the client retries the request with the matching `inputResponses`. See
[Multi Round-Trip Requests](/specification/2026-07-28/basic/patterns/mrtr).

```mermaid theme={null}
sequenceDiagram
    participant Client
    participant Server

    Client->>Server: request (id: 1)
    Server-->>Client: InputRequiredResult (inputRequests)
    Client->>Server: request (id: 2, original params + inputResponses)
    Server-->>Client: response
```

## Subscribe and Notify

To receive change notifications (list changes, resource updates), the client
sends a
[`subscriptions/listen`](/specification/2026-07-28/basic/patterns/subscriptions)
request; the reply is a long-lived stream of the requested notification
types. Stream state is scoped to the request: if the underlying channel is
lost, the client re-issues the request.

```mermaid theme={null}
sequenceDiagram
    participant Client
    participant Server

    Client->>Server: subscriptions/listen
    Server-->>Client: notifications/subscriptions/acknowledged
    note over Client,Server: Stream stays open
    Server-->>Client: notifications/* (tagged with subscriptionId)
```

## Adding Patterns

All core protocol features are built from these patterns. A protocol
revision that adds a pattern defines it on this page. Transports carry new
patterns without changes, because patterns are expressed entirely in terms
of requests, responses, and notifications.