# Multi Round-Trip Requests
Source: https://modelcontextprotocol.io/specification/2026-07-28/basic/patterns/mrtr

> [!NOTE]
>
> Multi Round-Trip Requests (MRTR) was introduced in this version of the MCP
> specification. This replaces the previous approach of sending server-initiated
> requests. Servers **MUST** send server-to-client requests (such as
> `roots/list`, `sampling/createMessage`, or `elicitation/create`) using the
> MRTR pattern. The previous pattern of server-initiated requests is no longer
> supported. This is a breaking change.

> [!NOTE]
>
> For brevity, the request examples on this page omit the `_meta` request
> metadata (`io.modelcontextprotocol/protocolVersion`,
> `io.modelcontextprotocol/clientInfo`, and
> `io.modelcontextprotocol/clientCapabilities`). Every request **MUST** include
> the required `_meta` fields; see
> [`_meta`](/specification/2026-07-28/basic/index#_meta).

## Multi Round-Trip Requests

The Model Context Protocol (MCP) defines several ways for servers to request additional information
from users during the processing of client requests (such as
`roots/list`, `sampling/createMessage`, or `elicitation/create`). The **multi round-trip requests** pattern
provides a standardized way to handle these server-requests without requiring a shared storage layer across
server instances or requiring stateful load balancing.

The high level flow functions as follows:

1. Client sends an initial request to the server with the parameters needed to perform the operation.
2. Server determines that additional information is required to fulfill the request and responds requesting more information.
3. Client gathers the requested information from the user or other sources, then retries the original request including the additional requested information.
4. Server determines it has sufficient information to complete the operation, and responds with the final result.

```mermaid theme={null}
sequenceDiagram
    participant C as Client
    participant S as Server
    C->>S: client request (id: 1, request params)
    note over S: Server needs more info <br/> to process request.
    S-->>C: Request for additional input.

    note over C: Client gathers input and <br/> retries initial request.
    C->>S: client request (id: 2, request params, requested input)
    note over S: Server has enough information <br/> to complete the request.
    S-->>C: Result (id: 2, result)
```

### Core Types

This flow is implemented in MCP using the following Types.

#### InputRequests

An [`InputRequests`](/specification/2026-07-28/schema#inputrequests) object is a map of server-client requests.
Keys are server-assigned string identifiers;
values are request objects (e.g., [`ElicitRequest`](/specification/2026-07-28/schema#elicitrequest), [`CreateMessageRequest`](/specification/2026-07-28/schema#createmessagerequest), or [`ListRootsRequest`](/specification/2026-07-28/schema#listrootsrequest)).

```json theme={null}
{
  "github_login": {
    "method": "elicitation/create",
    "params": {
      "mode": "form",
      "message": "Please provide your GitHub username",
      "requestedSchema": {
        "type": "object",
        "properties": {
          "name": { "type": "string" }
        },
        "required": ["name"]
      }
    }
  },
  "capital_of_france": {
    "method": "sampling/createMessage",
    "params": {
      "messages": [
        {
          "role": "user",
          "content": {
            "type": "text",
            "text": "What is the capital of France?"
          }
        }
      ],
      "systemPrompt": "You are a helpful assistant.",
      "maxTokens": 100
    }
  }
}
```

#### InputResponses

An [`InputResponses`](/specification/2026-07-28/schema#inputresponses) object is a map of client responses to the server requests.
Keys correspond to the keys in the `InputRequests` map; values are the client's result for each request (e.g., [`ElicitResult`](/specification/2026-07-28/schema#elicitresult), [`CreateMessageResult`](/specification/2026-07-28/schema#createmessageresult), or [`ListRootsResult`](/specification/2026-07-28/schema#listrootsresult)).

```json theme={null}
{
  "github_login": {
    "action": "accept",
    "content": {
      "name": "octocat"
    }
  },
  "capital_of_france": {
    "role": "assistant",
    "content": {
      "type": "text",
      "text": "The capital of France is Paris."
    },
    "model": "claude-3-sonnet-20240307",
    "stopReason": "endTurn"
  }
}
```

#### InputRequiredResult

An [`InputRequiredResult`](/specification/2026-07-28/schema#inputrequiredresult) is a type of [`Result`](/specification/2026-07-28/basic#responses),
indicating that additional input is needed before the request can be completed.

* `inputRequests` *(optional)*: An [`InputRequests`](/specification/2026-07-28/schema#inputrequests) map of server-initiated requests that the client must fulfill.
* `requestState` *(optional)*: An opaque string meaningful only to the server. Clients **MUST NOT** inspect, parse, modify, or make any assumptions about its contents.

```json theme={null}
{
  "jsonrpc": "2.0",
  "id": 1,
  "result": {
    "resultType": "input_required",
    "inputRequests": {
      // Elicitation request.
      "github_login": {
        "method": "elicitation/create",
        "params": {
          "mode": "form",
          "message": "Please provide your GitHub username",
          "requestedSchema": {
            "type": "object",
            "properties": {
              "name": { "type": "string" }
            },
            "required": ["name"]
          }
        }
      },
      // Sampling request.
      "capital_of_france": {
        "method": "sampling/createMessage",
        "params": {
          "messages": [
            {
              "role": "user",
              "content": {
                "type": "text",
                "text": "What is the capital of France?"
              }
            }
          ],
          "modelPreferences": {
            "hints": [{ "name": "claude-3-sonnet" }],
            "intelligencePriority": 0.8,
            "speedPriority": 0.5
          },
          "systemPrompt": "You are a helpful assistant.",
          "maxTokens": 100
        }
      }
    },
    "requestState": "AEAD-protected blob"
  }
}
```

### Supported Requests

Servers **MAY** send `InputRequiredResult` responses on the following client requests:

| Client Request | Supports InputRequiredResult |
| - | - |
| [`prompts/get`](/specification/2026-07-28/server/prompts#getting-a-prompt) | Yes |
| [`resources/read`](/specification/2026-07-28/server/resources#reading-resources) | Yes |
| [`tools/call`](/specification/2026-07-28/server/tools#calling-tools) | Yes |

Servers **MUST NOT** send `InputRequiredResult` responses on any other client requests.

### Basic Workflow

The basic workflow describes how a server can request additional input from the client as part of a client-server request.
In this example we use `tools/call` as the client request, but the same pattern applies to any of the supported requests listed above.

Notably, it allows servers to request additional information without maintaining any server-side state.
The server encodes any needed context into the `requestState` field, which the client echoes back on retry.

```mermaid theme={null}
sequenceDiagram
    participant U as User
    participant C as Client
    participant S as Server
    C->>S: tools/call (id: 1)
    note over S: Server needs more info via Elicitation
    S-->>C: InputRequiredResult (id: 1, ElicitRequest, requestState)
    note over C,S: Initial Request Terminated

    C->>U: Prompts user for input
    U-->>C: Provides responses

    note over C: Client retries tool call <br/> with inputResponses and requestState
    C->>S: tools/call (id: 2, ElicitResult, requestState)
    note over S: Server reconstitutes state<br/>Completes execution
    S-->>C: Result (id: 2, CallToolResult)
```

Note that the requests in each step are completely independent: the server processing the retry does not need any information beyond
what is directly present in the retry request.

#### Server Requirements (Basic Workflow)

1. Servers **MAY** respond to any [supported client request](#supported-requests) with an `InputRequiredResult`.

2. The `InputRequiredResult` **MAY** include an `inputRequests` field.
   * `inputRequests` keys are server assigned identifiers and **MUST** be unique within the scope of the request.
   * `inputRequests` values are request objects that **MUST** be one of [`ElicitRequest`](/specification/2026-07-28/schema#elicitrequest), [`CreateMessageRequest`](/specification/2026-07-28/schema#createmessagerequest), or [`ListRootsRequest`](/specification/2026-07-28/schema#listrootsrequest)

3. The `InputRequiredResult` **MAY** include a `requestState` field. If specified, this field is an opaque string meaningful only to the server. Servers are free to encode the state in any format (e.g. base64-encoded JSON, encrypted JWT, serialized binary).

4. If a client request contains a `requestState` field, servers **MUST** treat `requestState` as an attacker-controlled input. If `requestState` influences authorization, resource access, or business logic, servers **MUST** protect its integrity (e.g. HMAC or AEAD)
   and **MUST** reject state that fails verification. Integrity protection **MAY** be omitted only when tampering can cause nothing worse than request failure.

5. To prevent replay, servers **SHOULD** include the following inside the integrity-protected `requestState` payload and verify each on receipt:
   * the authenticated principal, rejecting state presented by a different principal.
   * a short expiry (TTL), rejecting state presented after it lapses;
   * an identifier for the originating request, e.g. the method name and a digest of its salient parameters, rejecting state presented on a request that does not match.
     > [!WARNING]
     >
     > Note that these measures bound the replay window and prevent cross-user
     > and cross-request reuse, but do not by themselves guarantee single-use.
     > Servers for which a given `requestState` must be consumed at most once
     > (e.g., one-time redemptions) **MUST** enforce that invariant server-side.

6. Servers **MUST** include at least one of `inputRequests` or `requestState` in every `InputRequiredResult` response.

7. Servers **MUST NOT** send an `inputRequests` that the client has not declared support for in its capabilities. For example, if a client does not declare support for `elicitation`, the server **MUST NOT** include any `elicitation/create` requests in the `inputRequests` field.

8. Servers **MUST NOT** assume that clients will fulfill the `inputRequests` or retry the original request. Servers **MAY** choose to return an `InputRequiredResult` on multiple attempts at the same request if they want to repeatedly prompt the user for information until they have what they need to complete the request.

#### Client Requirements (Basic Workflow)

1. If a client receives an `InputRequiredResult` that contains the `inputRequests` field, the client **MUST** construct the requested
   inputs before retrying the original request. If the `InputRequiredResult` does *not* contain the `inputRequests` field,
   the client **MAY** retry the original request immediately.
2. If an `InputRequiredResult` contains the `requestState` field, the client **MUST** echo back the exact value of that field when retrying the original request.
   Clients **MUST NOT** inspect, parse, modify, or make any assumptions about the `requestState` contents. If the `InputRequiredResult` does not contain a `requestState` field, the client **MUST NOT** include one in the retry.
3. The JSON-RPC `id` **MUST** be different between the initial request and the retry, as they are independent requests.
4. Both the `inputRequests` and `requestState` fields affect only the client's retry of the original request. They **MUST NOT** be used for any other request that the client may be sending in parallel.

### Error Handling

Servers **SHOULD** validate that the data provided by the client is a valid `InputResponses` object and that the information inside can be correctly parsed.
Protocol errors (malformed JSON, invalid schema, internal server errors) **SHOULD** return a JSON-RPC error response with an appropriate error code and message.

If additional, unexpected parameters are provided in the `InputResponses` object, the server **SHOULD** ignore any information it does not recognize or need.

If the client fails to send all the information requested in a previous `InputRequests`, and the missing information is necessary for the server to process the request,
the server **SHOULD** respond with a new `InputRequiredResult` requesting the missing information again, rather than returning an error.

### Security Considerations

Because `requestState` passes through the client, malicious or compromised clients could attempt to modify it to alter server behavior,
bypass authorization checks, or corrupt server logic. Servers **MUST** validate request state as described in the [server requirements](#server-requirements-basic-workflow) above.