# Progress
Source: https://modelcontextprotocol.io/specification/2026-07-28/basic/patterns/progress

The Model Context Protocol (MCP) supports optional progress tracking for long-running
operations through notification messages. The server **MAY** send progress notifications
to report the status of requests the client has issued.

> [!NOTE]
>
> For brevity, the request example on this page shows only `progressToken` and
> omits the `_meta` request metadata (`io.modelcontextprotocol/protocolVersion`,
> `io.modelcontextprotocol/clientInfo`, and
> `io.modelcontextprotocol/clientCapabilities`). Every request **MUST** include
> the required `_meta` fields; see
> [`_meta`](/specification/2026-07-28/basic/index#_meta).

## Progress Flow

When a client wants to *receive* progress updates for a request, it includes a
`progressToken` in the request metadata.

* Progress tokens **MUST** be a string or integer value
* Progress tokens can be chosen by the client using any means, but **MUST** be unique
  across all active requests.

```json theme={null}
{
  "jsonrpc": "2.0",
  "id": 1,
  "method": "some_method",
  "params": {
    "_meta": {
      "progressToken": "abc123"
    }
  }
}
```

The server **MAY** then send progress notifications containing:

* The original progress token
* The current progress value so far
* An optional "total" value
* An optional "message" value

```json theme={null}
{
  "jsonrpc": "2.0",
  "method": "notifications/progress",
  "params": {
    "progressToken": "abc123",
    "progress": 50,
    "total": 100,
    "message": "Reticulating splines..."
  }
}
```

* The `progress` value **MUST** increase with each notification, even if the total is
  unknown.
* The `progress` and the `total` values **MAY** be floating point.
* The `message` field **SHOULD** provide relevant human readable progress information.

## Behavior Requirements

1. Progress notifications **MUST** only reference tokens that:
   * Were provided in an active request
   * Are associated with an in-progress operation

2. Servers receiving a request with a progress token **MAY**:
   * Choose not to send any progress notifications
   * Send notifications at whatever frequency they deem appropriate
   * Omit the total value if unknown

```mermaid theme={null}
sequenceDiagram
    participant Client
    participant Server

    Note over Client,Server: Request with progress token
    Client->>Server: Method request with progressToken

    Note over Client,Server: Progress updates
    Server-->>Client: Progress notification (0.2/1.0)
    Server-->>Client: Progress notification (0.6/1.0)
    Server-->>Client: Progress notification (1.0/1.0)

    Note over Client,Server: Operation complete
    Server->>Client: Method response
```

## Implementation Notes

* Clients and servers **SHOULD** track active progress tokens
* Both parties **SHOULD** implement rate limiting to prevent flooding
* Progress notifications **MUST** stop after completion