# Subscriptions
Source: https://modelcontextprotocol.io/specification/2026-07-28/basic/patterns/subscriptions

`subscriptions/listen` opens a long-lived notification stream from the server to the
client. Unlike one-off requests, the stream stays open and delivers notifications until
the client cancels it. It replaces the former `resources/subscribe` RPC and the HTTP GET
endpoint.

## Opening a Stream

The client sends a `subscriptions/listen` request with a `notifications` filter
specifying which event types it wants to receive. The server **MUST NOT** send
notification types the client has not explicitly requested.

```json theme={null}
{
  "jsonrpc": "2.0",
  "id": 1,
  "method": "subscriptions/listen",
  "params": {
    "_meta": {
      "io.modelcontextprotocol/protocolVersion": "2026-07-28",
      "io.modelcontextprotocol/clientInfo": {
        "name": "ExampleClient",
        "version": "1.0.0"
      },
      "io.modelcontextprotocol/clientCapabilities": {}
    },
    "notifications": {
      "toolsListChanged": true,
      "resourceSubscriptions": ["file:///project/config.json"]
    }
  }
}
```

### Notification Filter

| Field | Type | Description |
| - | - | - |
| `toolsListChanged` | `boolean` | Receive `notifications/tools/list_changed` when tools change |
| `promptsListChanged` | `boolean` | Receive `notifications/prompts/list_changed` when prompts change |
| `resourcesListChanged` | `boolean` | Receive `notifications/resources/list_changed` when list changes |
| `resourceSubscriptions` | `string[]` | Receive `notifications/resources/updated` for these resource URIs |

All fields are optional. Omitting a field is equivalent to not subscribing to that
notification type.

## Acknowledgment

The server **MUST** send `notifications/subscriptions/acknowledged` as the first message
carrying the subscription's ID in `_meta` under `io.modelcontextprotocol/subscriptionId`,
and **MUST NOT** send any notification on the
subscription before it. On stdio, where every subscription shares one channel, this
ordering is defined per subscription ID and not per channel: messages belonging to other
subscriptions **MAY** be interleaved before it.

The `notifications` field in the acknowledgment reflects the subset the server agreed to
honor. Notification types the server does not support are omitted.

```json theme={null}
{
  "jsonrpc": "2.0",
  "method": "notifications/subscriptions/acknowledged",
  "params": {
    "_meta": {
      "io.modelcontextprotocol/subscriptionId": 1
    },
    "notifications": {
      "toolsListChanged": true,
      "resourceSubscriptions": ["file:///project/config.json"]
    }
  }
}
```

The client **SHOULD** check the acknowledged filter against what it requested and handle
any unsupported types gracefully.

## Receiving Notifications

All notifications delivered on the stream carry
`io.modelcontextprotocol/subscriptionId` in `_meta`, identifying the
`subscriptions/listen` request that opened the stream. The value is the JSON-RPC ID of
the `subscriptions/listen` request. In the examples above, the request used `"id": 1`,
so the acknowledgment and all subsequent notifications carry the subscription ID `1`.
On stdio, where all messages
share a single channel, clients **MUST** use this field to correlate notifications
with their originating subscription.

```json theme={null}
{
  "jsonrpc": "2.0",
  "method": "notifications/resources/updated",
  "params": {
    "_meta": {
      "io.modelcontextprotocol/subscriptionId": 1
    },
    "uri": "file:///project/config.json"
  }
}
```

## Multiple Concurrent Subscriptions

A client **MAY** have multiple active subscriptions concurrently — for example,
one listening for tools-list changes and another for resource updates. Each
subscription is identified by the JSON-RPC request ID of its
`subscriptions/listen` request, and every notification on the stream carries
that ID in
`io.modelcontextprotocol/subscriptionId` so clients can demultiplex them.

## Cancellation

A subscription ends when:

* The **client** cancels it — close the SSE stream (HTTP) or send
  `notifications/cancelled` referencing the `subscriptions/listen` request ID (stdio).
* The **server** tears it down (e.g., during shutdown) — it **SHOULD** send a
  successful `subscriptions/listen` response to signal a graceful end (see
  [Graceful Closure](#graceful-closure)), then close the stream.
* The underlying transport closes (HTTP timeout, TCP disconnect, stdio process
  exit).

### Graceful Closure

When the server ends a subscription on its own initiative (for example, during
shutdown), it **SHOULD** respond to the original `subscriptions/listen` request
with a completion result before closing the stream. The result carries no
method-specific data beyond the standard result fields and subscription
metadata. This is the JSON-RPC response to the long-lived request, correlated by
its `id`, and signals that the subscription ended gracefully — as opposed to an
abrupt transport drop, which carries no response.

```json theme={null}
{
  "jsonrpc": "2.0",
  "id": 1,
  "result": {
    "resultType": "complete",
    "_meta": {
      "io.modelcontextprotocol/subscriptionId": 1
    }
  }
}
```

Like every other message on the stream, the response carries
`io.modelcontextprotocol/subscriptionId` in `_meta`, identifying which
subscription it closes. The value matches the JSON-RPC `id` of the originating
`subscriptions/listen` request.

A client that receives this response knows the subscription closed cleanly; a
transport that closes without it indicates an unexpected disconnect, which the
client **MAY** treat as a trigger to reconnect.

On **stdio**, if the connection is terminated and then re-established, the
client **MUST** re-send `subscriptions/listen` to re-establish its
subscriptions — the server holds no subscription state across reconnections.

See [Cancellation][cancellation] for the full rules.

[cancellation]: /specification/2026-07-28/basic/patterns/cancellation